# Retrieval Augmented Generation with Claude

Learn how to enhance Claude's capabilities with domain-specific knowledge using Retrieval Augmented Generation (RAG).

## Contents

- `guide.ipynb`: Main tutorial notebook
- `data/`: Data files for examples and testing
- `evaluation/`: Evaluation scripts using Promptfoo

For evaluation instructions, see `evaluation/README.md`.
