# Evaluations with Promptfoo

### Pre-requisities 
To use Promptfoo you will need to have node.js & npm installed on your system. For more information follow [this guide](https://docs.npmjs.com/downloading-and-installing-node-js-and-npm)  

You can install promptfoo using npm or run it directly using npx. In this guide we will use npx.  

*Note: For this example you will not need to run `npx promptfoo@latest init` there is already an initialized `promptfooconfig.yaml` file in this directory*  

See the official docs [here](https://www.promptfoo.dev/docs/getting-started)  


### Getting Started
The evaluation is orchestrated by the `promptfooconfig...` `.yaml` files. In our application we divide the evaluation logic between `promptfooconfig_retrieval.yaml` for evaluating the retrieval system and `promptfooconfig_end_to_end.yaml` to evaluate the end to end performance. In each of these files we define the following sections

### Retrieval Evaluations

- Prompts
    - Promptfoo enables you to import prompts in many different formats. You can read more about this [here](https://www.promptfoo.dev/docs/configuration/parameters).
    - In our case, we skip providing a new prompt each time, and merely pass through the `{{query}}` to each retrieval 'provider' for evaluation
- Providers
    - Instead of using a standard LLM provider, we wrote custom providers for each retrieval method found in `guide.ipynb`
- Tests
    - We will use the same data that was used in `guide.ipynb`. We split it into `end_to_end_dataset.csv` and `retrieval_dataset.csv` and added an `__expected` column to each dataset which allows us to automatically run assertions for each row
    - You can find our retrieval evaluation logic in `eval_end_to_end.py`

### End to End Evaluations

- Prompts
    - Promptfoo enables you to import prompts in many different formats. You can read more about this [here](https://www.promptfoo.dev/docs/configuration/parameters).
    - We have 3 prompts in our end to end evaluation config: each of which corresponds to a method use
        - The functions are identical to those used in `guide.ipynb` except that instead of calling the Claude API they just return the prompt. Promptfoo then handles the orchestration of calling the API and storing the results.
        - You can read more about prompt functions [here](https://www.promptfoo.dev/docs/configuration/parameters#prompt-functions). Using python allows us to reuse the VectorDB class which is necessary for RAG, this is defined in `vectordb.py`.
- Providers
    - With Promptfoo you can connect to many different LLMs from different platforms, see [here for more](https://www.promptfoo.dev/docs/providers). In `guide.ipynb` we used Claude Haiku with default sampling settings. We will use Promptfoo to experiment with different models.
- Tests
    - We will use the same data that was used in `guide.ipynb`. We split it into `end_to_end_dataset.csv` and `retrieval_dataset.csv` and added an `__expected` column to each dataset which allows us to automatically run assertions for each row
    - Promptfoo has a wide array of built in tests which can be found [here](https://www.promptfoo.dev/docs/configuration/expected-outputs/deterministic).
    - You can find the test logic for the retrieval system in `eval_retrieval.py` and the test logic for the end to end system in `eval_end_to_end.py`
- Output
    - We define the path for the output file. Promptfoo can output results in many formats, [see here](https://www.promptfoo.dev/docs/configuration/parameters/#output-file). Alternatively you can use Promptfoo's web UI, [see here](https://www.promptfoo.dev/docs/usage/web-ui).


### Run the eval

To get started with Promptfoo open your terminal and navigate to this directory (`./evaluation`).

Before running your evaluation you must define the following enviroment variables:

`export ANTHROPIC_API_KEY=YOUR_API_KEY`  
`export VOYAGE_API_KEY=YOUR_API_KEY`

From the `evaluation` directory, run one of the following commands.  

- To evaluate the end to end system performance: `npx promptfoo@latest eval -c promptfooconfig_end_to_end.yaml --output ../data/end_to_end_results.json`

- To evaluate the retrieval system performance in isolation: `npx promptfoo@latest eval -c promptfooconfig_retrieval.yaml --output ../data/retrieval_results.json`

When the evaluation is complete the terminal will print the results for each row in the dataset. You can also run `npx promptfoo@latest view` to view outputs in the promptfoo UI viewer.